# Google Calendar
Source: https://claude.com/docs/connectors/google/calendar

Connect Google Calendar so Claude can answer questions about your meetings and availability, and add, change, or delete events for you.

The Google Calendar connector lets Claude answer questions about your meetings, attendees, and availability. Claude can also add, change, or delete events for you and respond to invitations. It's available on [every Claude plan](https://claude.com/pricing): Free, Pro, Max, Ultra, Team, and Enterprise.

> [!NOTE]
>
> In some settings, such as **Auto**, Claude can change your calendar without asking you first. To approve each change yourself, see [Approve changes to your calendar](#approve-changes-to-your-calendar) before you start.

By the end of this page you have connected your Google account and asked Claude a first question about your schedule.

> [!NOTE]
>
> If your organization uses Outlook or Teams calendars, see [Microsoft 365](/docs/connectors/microsoft/365) instead.

## Connect Google Calendar

You connect Google Calendar once from your connector settings, and Claude can then use it in any conversation where you turn the connector on.

**1. Open the Connectors directory**

Go to the [Connectors directory](https://claude.ai/customize/connectors) in claude.ai.

**2. Connect Google Calendar**

Find **Google Calendar** and select it to open its page. Then select **Connect**, **Connect to Claude**, or **Add**, whichever the page shows.

**3. Sign in to Google**

Sign in to your Google account and grant the requested permissions.

When sign-in finishes and you're back in Claude, Google Calendar is in [the list of your connectors](https://claude.ai/customize/connectors/yours), with no **Connect** button.

On Team and Enterprise plans, Google Calendar doesn't appear in your connector list until an Owner or Primary Owner enables it for your organization. For the full walkthrough, including troubleshooting, see [Get started with connectors](/docs/connectors/getting-started).

## Try the connector

In a conversation, select **+** at the lower left of the message box, find **Google Calendar** under **Connectors** or **Plugins**, and turn it on. Then ask a question about your schedule, or ask Claude to add or change an event. For example, ask Claude:

* What meetings do I have tomorrow?
* When is my next meeting with the product team?
* Do I have any conflicts next week?
* Who's attending the budget review meeting?
* Add a 30-minute budget review to my calendar on Friday at 2 PM

You can follow up in the same conversation to ask about attendees, event timing and duration, or related meetings and patterns.

> [!NOTE]
>
> When Claude adds, changes, or deletes an event, Google Calendar can email its guests. To avoid that, tell Claude not to notify them.

## Approve changes to your calendar

By default, Claude reads your calendar without asking once connected. To approve each change yourself, such as adding or deleting an event, check these settings before you ask for a change:

* **Permission mode**: if your message box has this setting, select **Manual**, which can also read **Manually approve**. In Claude for iOS and Android, select **+** to find it. In **Auto**, Claude can use a **Needs approval** tool without asking unless an automated check flags the action as risky, and new conversations can start in **Auto**. The check can miss risky actions. If you select **Skip all approvals** in Cowork, you lose that check too.
* **Tool permissions**: go to [your connectors](https://claude.ai/customize/connectors/yours), select **Google Calendar**, and find **Tool permissions**. Tools that make changes start at **Needs approval**. If you select **Always allow**, Claude can use that tool without asking until you select **Needs approval** again. To turn a tool off, select **Blocked**.
* **Scheduled tasks**: each task has its own approval mode, so select **Manual** for a task that uses Google Calendar. If you select **Allow for all scheduled runs** when Claude asks, later runs can use that tool without asking. To undo that, open the scheduled task, set it to **Manual**, and remove any approval under **Always allowed**.

> [!NOTE]
>
> If the message box shows **Chat** and **Cowork**, a conversation you start in **Chat** doesn't have **Permission mode**, and Claude follows the connector's **Tool permissions** there.

On Team and Enterprise plans, an Owner or Primary Owner can limit these choices. Claude can also still ask there before it makes a change, even at **Always allow** or in **Auto**.

When Claude asks, read the request and select **Allow once** to approve that change. Claude asks again next time.

## Privacy and data handling

You authenticate directly with your Google account, and Claude's access follows these rules:

* Claude accesses only data from the Google account you connected
* Claude reads your calendar only when your request calls for it, except in:
  * [Claude Duet](https://support.claude.com/en/articles/17631495-get-started-with-claude-duet), which checks your connected apps every few hours
  * [Claude Meetings](https://support.claude.com/en/articles/18325154-use-claude-meetings) (beta), which also uses your Google Calendar connection and works differently
* Claude retrieves the minimum information needed to answer your question
* Your existing calendar permissions apply, so Claude can search only the calendars you can access

## Next steps

* [Gmail](/docs/connectors/google/gmail): search and analyze your emails
* [Google Drive](/docs/connectors/google/drive): search and read your Drive files
* [Add a connector from the directory](/docs/connectors/getting-started#add-a-connector-from-the-directory): find a connector for another service in the directory and connect it
* [Connectors directory](/docs/connectors/directory): browse verified and community integrations
* [Use Google Workspace connectors](https://support.claude.com/en/articles/10166901-use-google-workspace-connectors): edit Google Docs, Sheets, and Slides live, and find the setup steps for a Google Workspace admin