# Google Drive
Source: https://claude.com/docs/connectors/google/drive

Connect Google Drive so Claude can search, read, and create files, and use Drive files in chats and projects.

The Google Drive connector lets Claude search your Google Drive, read the files it finds, and make changes there, such as creating, sharing, moving, or trashing a file. Google limits what the connector can change, so Claude may not be able to rename, share, move, or trash a file it didn't create. Make those changes in Google Drive.

The connector is available on [every Claude plan](https://claude.com/pricing): Free, Pro, Max, Ultra, Team, and Enterprise.

Google builds and runs the connector, and each person who uses it signs in with their own Google account, so Claude can reach only the files that account can open. Once you connect it, you can turn it on in any Claude conversation and pick Drive files to add to a chat or to a project's knowledge.

> [!NOTE]
>
> In some settings, such as **Auto**, Claude can create files, and share, move, or trash the files it created, without asking you first. To approve each change yourself, see [Approve changes to your files](#approve-changes-to-your-files) before you start.

To get going, [connect Google Drive](#connect-google-drive) and then [try a first question](#try-the-connector).

> [!NOTE]
>
> If you want Claude to search your email or calendar rather than your files, see [Gmail](/docs/connectors/google/gmail) or [Google Calendar](/docs/connectors/google/calendar).

## Connect Google Drive

You connect Google Drive once from your connector settings, and Claude can then use it in any conversation where you turn the connector on.

**1. Open the Connectors directory**

Go to the [Connectors directory](https://claude.ai/customize/connectors) in claude.ai.

**2. Connect Google Drive**

Find **Google Drive** and select it to open its page. Then select **Connect**, **Connect to Claude**, or **Add**, whichever the page shows.

**3. Sign in to Google**

Sign in to your Google account and grant the requested permissions.

When sign-in finishes and you're back in Claude, Google Drive is in [the list of your connectors](https://claude.ai/customize/connectors/yours), with no **Connect** button.

On Team and Enterprise plans, Google Drive doesn't appear in your connector list until an Owner adds it for your organization. Each member then connects their own Google account. For the full walkthrough, including troubleshooting, see [Get started with connectors](/docs/connectors/getting-started).

## What Claude can read from Drive

With the connector turned on in a conversation, Claude can search your Drive, list your recent files, check a file's details and who it's shared with, and read a file's content. The table shows which file types Claude can read this way.

| File type | Claude can read it |
| - | - |
| Google Docs | Yes |
| Google Sheets | Yes |
| Google Slides | Yes |
| PDF | Yes |
| Word, Excel, and PowerPoint files | Yes |
| OpenDocument text, spreadsheet, and presentation files | Yes |
| PNG and JPEG images | Yes |

To have Claude read the comments in a Google Doc, Sheet, or Slides file, ask about them in your message.

For a very large file of any type, the content Claude receives can be incomplete.

## Add Drive files to a chat or project

Besides letting Claude search on its own, you can pick specific Drive files yourself. A file you pick is attached to the conversation, or added to a [project](https://support.claude.com/en/articles/9517075-what-are-projects)'s knowledge so every chat in that project can use it. The picker lists your Google Docs, Sheets, and Slides.

> [tab] In a chat
>
> **1. Open the add menu**
>
> In the conversation, select **+** at the lower left of the message box.
>
> **2. Choose Google Drive**
>
> Select **Connectors**, then **Add from Google Drive**. If your menu has no **Connectors** row, select **Plugins**, then **Files**, then **Add from Google Drive** if it's listed.
>
> **3. Pick a file**
>
> Search for the file by name, or select it from the list. If the list has no search box, type the name in **Search plugins**, in the **Plugins** list.
>
> **4. Send your message**
>
> Write your question and send it.
>
> Claude works from a copy of the file made when you pick it, so edits you make in Drive afterward aren't in that copy. To use the edited version, add the file again in a later message. With the connector [turned on in the conversation](#try-the-connector), you can also ask Claude to read the file from Drive.

> [tab] In a project
>
> You can add Drive files only to a private project. In a project that isn't private, the **Drive** option is dimmed and shows **Only accessible from private projects**. To add a file to a private project's knowledge:
>
> **1. Open the add menu**
>
> Open the project. In the **Files** or **Context** section, select **Add** or the **+** button, whichever you see.
>
> **2. Choose Drive**
>
> Select **Drive**.
>
> **3. Pick a file**
>
> Search for the file, paste its Google Drive URL, or select it from the list.
>
> The file appears in the project's knowledge and is available to Claude in every chat in that project. Its content refreshes from Drive periodically when you open the project.

Claude receives a text version of each file you add this way:

* **Google Docs**: converted to Markdown, without the images in the document
* **Google Sheets**: converted to CSV, with every tab included
* **Google Slides**: converted to plain text

Google caps exports of Docs, Sheets, and Slides at about 10 MB. For a file over that cap, Claude receives the file's name and details but not its content.

## Try the connector

In a conversation, select **+** at the lower left of the message box, find **Google Drive** under **Connectors** or **Plugins**, and turn it on. Then ask a question that needs your files, or ask Claude to create a file. For example, ask Claude:

* Find the design brief for the onboarding project in my Drive and summarize the open decisions
* Read the Q3 budget spreadsheet and tell me which lines are over plan
* What files have I worked on in the last week?
* Create a file in my Drive with the summary you just wrote

You can follow up in the same conversation to ask about another file or a detail in the same one.

To have Claude edit a Google Doc, Sheet, or Slides file, connect the separate Google Docs, Google Sheets, or Google Slides connector from the [Connectors directory](https://claude.ai/customize/connectors).

## Approve changes to your files

By default, Claude searches and reads your files without asking once connected. To approve each change yourself, such as creating a file or sharing one that Claude created, check these settings before you ask for a change:

* **Permission mode**: if your message box has this setting, select **Manual**, which can also read **Manually approve**. In Claude for iOS and Android, select **+** to find it. In **Auto**, Claude can use a **Needs approval** tool without asking unless an automated check flags the action as risky, and new conversations can start in **Auto**. The check can miss risky actions. If you select **Skip all approvals** in Cowork, you lose that check too.
* **Tool permissions**: go to [your connectors](https://claude.ai/customize/connectors/yours), select **Google Drive**, and find **Tool permissions**. Tools that make changes start at **Needs approval**. If you select **Always allow**, Claude can use that tool without asking until you select **Needs approval** again. To turn a tool off, select **Blocked**.
* **Scheduled tasks**: each task has its own approval mode, so select **Manual** for a task that uses Google Drive. If you select **Allow for all scheduled runs** when Claude asks, later runs can use that tool without asking. To undo that, open the scheduled task, set it to **Manual**, and remove any approval under **Always allowed**.

> [!NOTE]
>
> If the message box shows **Chat** and **Cowork**, a conversation you start in **Chat** doesn't have **Permission mode**, and Claude follows the connector's **Tool permissions** there.

On Team and Enterprise plans, an Owner or Primary Owner can limit these choices. Claude can also still ask there before it makes a change, even at **Always allow** or in **Auto**.

When Claude asks, read the request and select **Allow once** to approve that change. Claude asks again next time.

## Reconnect or remove Google Drive

Everything about the connector after you've added it is on its own page. Go to [your connectors](https://claude.ai/customize/connectors/yours) and select **Google Drive**. From that page you can:

* **Reconnect**: if Claude has lost access to your Google account, the connector's row shows **Reconnect**. Select it and sign in again
* **Disconnect**: select **Disconnect**, on the page or in its three-dot menu, to sign Claude out of Google. To sign in again later, [connect Google Drive](#connect-google-drive) again
* **Remove**: open the three-dot menu and select **Remove** to take the connector off your account

If a reconnection error keeps coming back, select **Disconnect**, then [connect Google Drive](#connect-google-drive) again.

## Next steps

* [Gmail](/docs/connectors/google/gmail): search and analyze your emails
* [Google Calendar](/docs/connectors/google/calendar): access your calendar information
* [Get started with connectors](/docs/connectors/getting-started#manage-or-disconnect-a-connector): set tool permissions and manage any connector
* [Add a connector from the directory](/docs/connectors/getting-started#add-a-connector-from-the-directory): find a connector for another service in the directory and connect it
* [Connectors directory](/docs/connectors/directory): browse verified and community integrations
* [Use Google Workspace connectors](https://support.claude.com/en/articles/10166901-use-google-workspace-connectors): edit Google Docs, Sheets, and Slides live, and find the setup steps for a Google Workspace admin