# Gmail
Source: https://claude.com/docs/connectors/google/gmail

Connect Gmail so Claude can search your email, answer questions, draft, send, reply to, forward, and label email, move it to Trash, or mark it as spam.

The Gmail connector lets Claude search your email and answer questions from what it finds. Claude can also draft, send, reply to, forward, and label email for you, move it to Trash, or mark it as spam. The connector is available on [every Claude plan](https://claude.com/pricing): Free, Pro, Max, Ultra, Team, and Enterprise.

> [!NOTE]
>
> In some settings, such as **Auto**, Claude can send and change email without asking you first. To approve each change yourself, see [Approve changes to your email](#approve-changes-to-your-email) before you start.

By the end of this page you have connected your Google account and asked Claude a first question about your email.

> [!NOTE]
>
> If your organization uses Outlook, see [Microsoft 365](/docs/connectors/microsoft/365) instead.

## Connect Gmail

You connect Gmail once from your connector settings, and Claude can then use it in any conversation where you turn the connector on.

**1. Open the Connectors directory**

Go to the [Connectors directory](https://claude.ai/customize/connectors) in claude.ai.

**2. Connect Gmail**

Find **Gmail** and select it to open its page. Then select **Connect**, **Connect to Claude**, or **Add**, whichever the page shows.

**3. Sign in to Google**

Sign in to your Google account and grant the requested permissions.

When sign-in finishes and you're back in Claude, Gmail is in [the list of your connectors](https://claude.ai/customize/connectors/yours), with no **Connect** button.

On Team and Enterprise plans, Gmail doesn't appear in your connector list until an Owner or Primary Owner enables it for your organization. For the full walkthrough, including troubleshooting, see [Get started with connectors](/docs/connectors/getting-started).

## Try the connector

In a conversation, select **+** at the lower left of the message box, find **Gmail** under **Connectors** or **Plugins**, and turn it on. Then ask a question that needs your email, or ask Claude to write one. For example, ask Claude:

* What did Sarah say about the project deadline?
* Find emails about the Q4 budget review
* Summarize my conversation with the sales team last week
* Draft an email to the sales team about next week's review

You can follow up in the same conversation to ask for more detail, find related threads, or summarize a longer exchange.

In a chat with [code execution and file creation](https://support.claude.com/en/articles/12111783-create-and-edit-files-with-claude) on, Claude can also read an email's attachments of up to 12 MB each, unless your organization's settings prevent it. For example, ask Claude to summarize the PDF attached to an email.

## Approve changes to your email

By default, Claude searches and reads your email without asking once connected. To approve each change yourself, such as sending a message, moving it to Trash, or marking it as spam, check these settings before you ask for a change:

* **Permission mode**: if your message box has this setting, select **Manual**, which can also read **Manually approve**. In Claude for iOS and Android, select **+** to find it. In **Auto**, Claude can use a **Needs approval** tool without asking unless an automated check flags the action as risky, and new conversations can start in **Auto**. The check can miss risky actions. If you select **Skip all approvals** in Cowork, you lose that check too.
* **Tool permissions**: go to [your connectors](https://claude.ai/customize/connectors/yours), select **Gmail**, and find **Tool permissions**. Tools that make changes start at **Needs approval**. If you select **Always allow**, Claude can use that tool without asking until you select **Needs approval** again. To turn a tool off, select **Blocked**.
* **Scheduled tasks**: each task has its own approval mode, so select **Manual** for a task that uses Gmail. If you select **Allow for all scheduled runs** when Claude asks, later runs can use that tool without asking. To undo that, open the scheduled task, set it to **Manual**, and remove any approval under **Always allowed**.

> [!NOTE]
>
> If the message box shows **Chat** and **Cowork**, a conversation you start in **Chat** doesn't have **Permission mode**, and Claude follows the connector's **Tool permissions** there.

On Team and Enterprise plans, an Owner or Primary Owner can limit these choices. Claude can also still ask there before it makes a change, even at **Always allow** or in **Auto**.

When Claude asks, read the request and select **Allow once** to approve that change. Claude asks again next time.

## Privacy and data handling

You authenticate directly with your Google account, and Claude's access follows these rules:

* Claude accesses only data from the Google account you connected
* Claude searches your email only when your request calls for it, except in [Claude Duet](https://support.claude.com/en/articles/17631495-get-started-with-claude-duet), which checks your connected apps every few hours
* Claude retrieves the minimum information needed to answer your question
* Your existing Gmail permissions apply, so Claude can search only the email you can access

## Next steps

* [Google Calendar](/docs/connectors/google/calendar): access your calendar information
* [Google Drive](/docs/connectors/google/drive): search and read your Drive files
* [Add a connector from the directory](/docs/connectors/getting-started#add-a-connector-from-the-directory): find a connector for another service in the directory and connect it
* [Connectors directory](/docs/connectors/directory): browse verified and community integrations
* [Use Google Workspace connectors](https://support.claude.com/en/articles/10166901-use-google-workspace-connectors): edit Google Docs, Sheets, and Slides live, and find the setup steps for a Google Workspace admin